# merchant-agent/managed-agents

The merchant agent as an Anthropic-hosted agent on the
[Managed Agents API](https://platform.claude.com/docs/en/managed-agents/overview) (beta).
The platform runs the loop and holds the session; the skills, prompt, and tool contracts
are the repo's; your back-office systems stay behind an MCP server you host, which
stages every change and applies one only when the platform's approval prompt has been
answered. The agent sees what that server returns per call and nothing else.

```
your portal  ──user.message──►  hosted agent (agent.yaml: model and effort, system.md, skills)
             ◄──agent.message, agent.custom_tool_use, requires_action──┘   │ MCP over HTTPS, credential from a vault
                                                                          ▼
                                    your infrastructure: merchant-mcp-server -> MerchantBackend
```

| Path | Contents |
|---|---|
| `merchant-agent/agent.yaml` | The manifest: 5 skills, 18 merchant tools, 4 presentation tools |
| `merchant-agent/system.md` | The system prompt, derived from `merchant_agent.prompt.build_static_system`; its header lists what differs |
| [`merchant-mcp-server/`](merchant-mcp-server/) | The reference MCP server over a `MerchantBackend`; the part you replace |
| [`scheduled-digest/`](scheduled-digest/) | A headless digest run on the Messages API runtime, for a job scheduler |
| `../../scripts/deploy_managed_agent.sh` | Resolves the manifest (`commerce_common.manifest`) and posts it; dry run by default |

## Quick start

```bash
scripts/deploy_managed_agent.sh merchant-agent/managed-agents/merchant-agent     # print the /v1/agents body

python merchant-agent/managed-agents/merchant-mcp-server/merchant_mcp_server.py
# Serves 127.0.0.1:8201/mcp; reach it through an HTTPS tunnel or your gateway (see its README).

export ANTHROPIC_API_KEY=<API_KEY>
export MERCHANT_MCP_URL=https://<YOUR_HOST>/mcp
scripts/deploy_managed_agent.sh merchant-agent/managed-agents/merchant-agent --live
```

The live deploy uploads the five skills, creates the agent, and prints its id. Sessions
need an environment and a vault holding the MCP server's credential; the platform matches
the vault entry to the manifest's server by URL.

```bash
H=(-H "content-type: application/json" -H "x-api-key: $ANTHROPIC_API_KEY"
   -H "anthropic-version: 2023-06-01" -H "anthropic-beta: managed-agents-2026-04-01")
curl -sS https://api.anthropic.com/v1/environments "${H[@]}" -d '{"name": "back-office",
  "config": {"type": "cloud", "networking": {"type": "limited", "allow_mcp_servers": true,
             "allowed_hosts": ["<YOUR_HOST>"]}}}'
curl -sS https://api.anthropic.com/v1/sessions "${H[@]}" -d '{"agent": "<AGENT_ID>",
  "environment_id": "<ENVIRONMENT_ID>", "vault_ids": ["<VAULT_ID>"]}'
```

Then post `user.message` events to the session and read its event stream.

## What your portal handles

- `agent.message`: assistant text; render it as chat.
- `agent.custom_tool_use`: a presentation tool call. Validate the payload against
  `merchant_agent/tools/presentation.py`, fill in metric values, alert records, and the
  change diff by id from your own systems (`merchant_agent/enrichment.py` is the
  reference join), render it, and reply with a `user.custom_tool_result`. Every call,
  `present_suggestions` included, needs a reply or the session waits. The reply's text
  arrives as the `agent.message` after the chips' result; here the model previews a
  staged change with `present_change_preview`.
- `session.status_idle` with `stop_reason: requires_action`: an `always_ask` tool is
  waiting. For `apply_change`, the change is already on a preview card; the operator's
  answer there becomes your `user.tool_confirmation`, and the server applies the change
  when it arrives. `save_memory` pauses the same way, so dispatch on the tool name.

## Tool permissions

The MCP toolset is deny-by-default: a tool the server adds is unusable until it is enabled
in the manifest. Reads and the `stage_*` tools run without confirmation, because staging
records a proposal and changes nothing live; `discard_change` runs the same way.
`apply_change` and `save_memory` are `always_ask`, and the pause on `apply_change` is
this path's approval surface: the server's `default_config` sets `require_host_approval=False`,
and a config you pass to `build_server` has to set it too, or every apply is held. The
provenance and guardrail checks run on every stage and apply either way.

- **Merchant tools** (from the `merchant` MCP server): `get_business_snapshot`, `query_metrics`, `get_campaign_performance`, `search_listings`, `get_listing`, `get_inventory_alerts`, `get_order_issues`, `get_pricing_context`, `get_pending_changes`, `recall_memories`, `stage_listing_update`, `stage_price_update`, `stage_inventory_action`, `stage_promotion`, `stage_campaign`, `discard_change`, `save_memory`, `apply_change`.
- **Presentation tools** (custom tools your portal executes): `present_metrics`, `present_digest`, `present_change_preview`, `present_suggestions`.

Of the built-in agent tools only `read` is enabled; the platform loads skill bodies with it.
`run_analysis` is not on this path: the manifest declares no such tool, and `system.md`
carries no analysis rule.

## Keeping the manifest in sync

The manifest references `../../skills/`, so skill edits reach the next deploy. `system.md`
is derived from `merchant_agent.prompt` and the custom tools in `agent.yaml` from
`merchant_agent.tools.registry`; `scripts/check.py` compares both, and the tool lists above,
with their sources. The MCP server reads its descriptions from the registry at startup.

What the server enforces is in [`docs/safety.md`](../../docs/safety.md); its README's
identity section is the change a production deployment makes.
